# Arctic Frost

A cool and crisp winter-inspired theme that conveys clarity, precision, and professionalism.

## Color Palette

- **Ice Blue**: `#d4e4f7` - Light backgrounds and highlights
- **Steel Blue**: `#4a6fa5` - Primary accent color
- **Silver**: `#c0c0c0` - Metallic accent elements
- **Crisp White**: `#fafafa` - Clean backgrounds and text

## Typography

- **Headers**: DejaVu Sans Bold
- **Body Text**: DejaVu Sans

## Best Used For

Healthcare presentations, technology solutions, winter sports, clean tech, pharmaceutical content.
