# Botanical Garden

A fresh and organic theme featuring vibrant garden-inspired colors for lively presentations.

## Color Palette

- **Fern Green**: `#4a7c59` - Rich natural green
- **Marigold**: `#f9a620` - Bright floral accent
- **Terracotta**: `#b7472a` - Earthy warm tone
- **Cream**: `#f5f3ed` - Soft neutral backgrounds

## Typography

- **Headers**: DejaVu Serif Bold
- **Body Text**: DejaVu Sans

## Best Used For

Garden centers, food presentations, farm-to-table content, botanical brands, natural products.
