# Desert Rose

A soft and sophisticated theme with dusty, muted tones perfect for elegant presentations.

## Color Palette

- **Dusty Rose**: `#d4a5a5` - Soft primary color
- **Clay**: `#b87d6d` - Earthy accent
- **Sand**: `#e8d5c4` - Warm neutral backgrounds
- **Deep Burgundy**: `#5d2e46` - Rich dark contrast

## Typography

- **Headers**: FreeSans Bold
- **Body Text**: FreeSans

## Best Used For

Fashion presentations, beauty brands, wedding planning, interior design, boutique businesses.
