# Forest Canopy

A natural and grounded theme featuring earth tones inspired by dense forest environments.

## Color Palette

- **Forest Green**: `#2d4a2b` - Primary dark green
- **Sage**: `#7d8471` - Muted green accent
- **Olive**: `#a4ac86` - Light accent color
- **Ivory**: `#faf9f6` - Backgrounds and text

## Typography

- **Headers**: FreeSerif Bold
- **Body Text**: FreeSans

## Best Used For

Environmental presentations, sustainability reports, outdoor brands, wellness content, organic products.
