# Golden Hour

A rich and warm autumnal palette that creates an inviting and sophisticated atmosphere.

## Color Palette

- **Mustard Yellow**: `#f4a900` - Bold primary accent
- **Terracotta**: `#c1666b` - Warm secondary color
- **Warm Beige**: `#d4b896` - Neutral backgrounds
- **Chocolate Brown**: `#4a403a` - Dark text and anchors

## Typography

- **Headers**: FreeSans Bold
- **Body Text**: FreeSans

## Best Used For

Restaurant presentations, hospitality brands, fall campaigns, cozy lifestyle content, artisan products.
