# Modern Minimalist

A clean and contemporary theme with a sophisticated grayscale palette for maximum versatility.

## Color Palette

- **Charcoal**: `#36454f` - Primary dark color
- **Slate Gray**: `#708090` - Medium gray for accents
- **Light Gray**: `#d3d3d3` - Backgrounds and dividers
- **White**: `#ffffff` - Text and clean backgrounds

## Typography

- **Headers**: DejaVu Sans Bold
- **Body Text**: DejaVu Sans

## Best Used For

Tech presentations, architecture portfolios, design showcases, modern business proposals, data visualization.
