# Ocean Depths

A professional and calming maritime theme that evokes the serenity of deep ocean waters.

## Color Palette

- **Deep Navy**: `#1a2332` - Primary background color
- **Teal**: `#2d8b8b` - Accent color for highlights and emphasis
- **Seafoam**: `#a8dadc` - Secondary accent for lighter elements
- **Cream**: `#f1faee` - Text and light backgrounds

## Typography

- **Headers**: DejaVu Sans Bold
- **Body Text**: DejaVu Sans

## Best Used For

Corporate presentations, financial reports, professional consulting decks, trust-building content.
