# Sunset Boulevard

A warm and vibrant theme inspired by golden hour sunsets, perfect for energetic and creative presentations.

## Color Palette

- **Burnt Orange**: `#e76f51` - Primary accent color
- **Coral**: `#f4a261` - Secondary warm accent
- **Warm Sand**: `#e9c46a` - Highlighting and backgrounds
- **Deep Purple**: `#264653` - Dark contrast and text

## Typography

- **Headers**: DejaVu Serif Bold
- **Body Text**: DejaVu Sans

## Best Used For

Creative pitches, marketing presentations, lifestyle brands, event promotions, inspirational content.
