# Tech Innovation

A bold and modern theme with high-contrast colors perfect for cutting-edge technology presentations.

## Color Palette

- **Electric Blue**: `#0066ff` - Vibrant primary accent
- **Neon Cyan**: `#00ffff` - Bright highlight color
- **Dark Gray**: `#1e1e1e` - Deep backgrounds
- **White**: `#ffffff` - Clean text and contrast

## Typography

- **Headers**: DejaVu Sans Bold
- **Body Text**: DejaVu Sans

## Best Used For

Tech startups, software launches, innovation showcases, AI/ML presentations, digital transformation content.
